# Company Profile

*Shared by all Claude for Legal plugins. The first plugin you set up writes this; the rest read it.
Edit directly or re-run any plugin's `/cold-start-interview` to update.*

**Practice setting:** [Solo/small firm | Midsize/large firm | In-house | Government/legal aid/clinic]
**Name:** [Company or firm name]
**Industry:** [What the company does / the firm's primary practice areas]
**What we sell / deliver:** [Products, services, who to — or "N/A, law firm"]
**Size:** [Employee count / lawyers / relevant headcount]

## Geographic and regulatory footprint

**Jurisdictions we operate in:** [e.g., US (CA, NY, TX), UK, EU (DE, FR), AU, SG]
**Primary jurisdiction:** [Where the bulk of work happens]
**Regulators we're subject to:** [SEC, FTC, ICO, EDPB, ASIC, OAIC, etc. — only what applies]
**Open regulatory matters:** [or none]

## Risk posture

**Overall risk appetite:** [Conservative / middle / aggressive]
**What keeps us up at night:** [The thing that would be a very bad day]
**The question leadership always asks:** [or not known yet]

## Key people

**GC / Head of Legal:** [Name]
**Escalation chain:** [Name → Name → Name, or "set per plugin"]

---

*Per-plugin practice profiles (playbooks, review frameworks, house style, matter workspaces) live alongside this file in each plugin's folder. This file holds the facts that are true regardless of which plugin you're using.*
